This crate is Anthropic's client library for the [Claude API](https://platform.claude.com/docs/en/api/overview).

> **Public beta.** This SDK is pre-release software licensed under Apache 2.0. Use of the Claude API is governed by your agreement with Anthropic.
>
> As we continue development, there may be breaking changes that require updates to your code.
>
> **We'd love your feedback!** Please share any suggestions, bug reports, feature requests, or general thoughts by [filing an issue](https://github.com/anthropics/anthropic-sdk-rust/issues/new).

```sh
cargo add anthropic
```

```no_run
use anthropic::{
    Client,
    types::messages::{MessageCreateParams, MessageParam, Model},
};

# #[cfg(feature = "reqwest")]
#[tokio::main]
async fn main() -> anthropic::Result<()> {
    let client = Client::from_env()?; // reads ANTHROPIC_API_KEY

    let params = MessageCreateParams::new(
        Model::ClaudeOpus5_6,
        [MessageParam::user("Hello, Claude")],
        1024,
    );
    let message = client.messages().create(params).await?;

    println!("{}", message.text());
    Ok(())
}
# #[cfg(not(feature = "reqwest"))]
# fn main() {}
```

A call fails with a [`CallError`]:

```no_run
use anthropic::CallError;

# async fn run(client: anthropic::Client, params: anthropic::types::messages::MessageCreateParams) {
match client.messages().create(params).await {
    Ok(message) => println!("{}", message.text()),
    Err(CallError::Api(e)) => eprintln!("the API returned status {}", e.status()),
    Err(e) => eprintln!("{e}"),
}
# }
```

# Cargo features

| Feature | Enables |
| --- | --- |
| `rustls` (default) | TLS for the default HTTP client, through rustls with aws-lc-rs as its crypto provider. Enables `reqwest`. |
| `log` (default) | tracing's `log`, which forwards the crate's [events](#logging) to the `log` crate if no `tracing` subscriber is installed. |
| `admin` | The Admin API, through `client.organization()`, `client.beta().organization()` and `client.beta().compliance()`. |
| `managed-agents` (default) | The [Managed Agents](https://platform.claude.com/docs/en/managed-agents/overview) methods of `client.beta()`: `agents`, `sessions`, `environments`, `deployments`, `deployment_runs`, `vaults`, `memory_stores`, `dreams` and `tunnels`. |
| `rustls-no-provider` | Like `rustls`, but with a crypto provider that your program installs. |
| `native-tls` | Like `rustls`, but with the system's TLS library. |
| `http2` | HTTP/2, where the server supports it. |
| `reqwest` | The default HTTP client, without TLS. Enabled by each TLS feature. Without it, provide your own HTTP client through [`transport`]. |
| `reqwest-0_13` | Configuring the default HTTP client with reqwest 0.13's own types, or passing your own `reqwest::Client`. |
| `rt-tokio` | Timeouts and retry delays through tokio's timer, and the methods that upload from or download to a file. Enabled by `reqwest`. |
| `jiff-0_2`, `time-0_3` | Conversions between [`Timestamp`] or [`Date`] and these crates' types. |
| `vertex` | [`platforms::vertex`], the client for Vertex AI. |
| `google-cloud` | [`platforms::google_cloud`], the client for Claude Models on Google Cloud. |
| `vertex-no-google-auth`, `google-cloud-no-google-auth` | Like `vertex` and `google-cloud`, but without the google-cloud-auth crate. Your program supplies the access tokens. |
| `schemars` | JSON schemas derived from Rust types, for structured outputs ([`parse`](resources::messages::Messages::parse), [`JsonOutputFormat::for_type`](types::messages::JsonOutputFormat::for_type)) and tools ([`Tool::for_type`](types::messages::Tool::for_type), [`Tool::strict_for_type`](types::messages::Tool::strict_for_type)). `BetaTool` and the other beta types have the same methods. |
| `aws` | The client for Claude Platform on AWS, in [`platforms::aws`]. |
| `bedrock` | The clients for Amazon Bedrock, in [`platforms`]. |
| `opentelemetry-0_33` | An OpenTelemetry span for each API call. |
| `foundry` | The client for Claude in Microsoft Foundry, in [`platforms::foundry`]. |
| `test-util` | The `transport::mock` module, `Message::mock` and `beta().webhooks().sign`, for testing code that calls the API. |

Cargo unifies features, so `log` also affects your other dependencies. So do serde_json's `preserve_order` and `float_roundtrip`, which this crate always enables.

Disabling `managed-agents` reduces the time and the memory that the build needs:

```sh
cargo add anthropic --no-default-features --features rustls,log
```

# Logging

The crate logs through [`tracing`](https://docs.rs/tracing) and prints nothing until your program adds a subscriber or a `log` logger.

| Target | Logs |
| --- | --- |
| `anthropic::http` | Retries (`info`), and each request and response with its headers (`debug`). Request header values are redacted, except for a few safe ones. |
| `anthropic::http::body` | Request bodies, and response bodies that are not streamed (`trace`). Known secret fields of JSON are redacted, but prompts and personal data are not. To log everything else, use the filter `info,anthropic=trace,anthropic::http::body=off`. |
| `anthropic` | Deprecated models and thinking settings (`warn`), lists that end early (`warn`), refusal fallbacks that fail or that have no state (`warn`), invalid response fields that did not fail the call (`info`), and a missing tracer provider (`debug`). |
| `anthropic::credentials` | Failures to refresh a token, credentials that hide others, and unknown settings in profiles. |

Redaction covers only these targets. The logs of other crates can show credentials, most of all at `trace`,
so leave them out where the logs are shared, for example with the filter `off,anthropic=debug`.

# Versioning and stability

The crate follows [SemVer as Cargo defines it](https://doc.rust-lang.org/cargo/reference/semver.html).
Items in `beta` modules may change in a minor release.

The minimum Rust version rises only in a minor release, to a compiler that is at least six months old, and the
changelog announces it three months ahead. A security fix may shorten both periods, and pre-releases are exempt.
